---
title: Action URLs
url: https://platform.claude.com/docs/en/api/user_profiles/action_urls
---

# Action URLs

## Create Action URL

**POST** `/v1/user_profiles/{user_profile_id}/action_urls`

Create a link that sends the profile's end customer to the Verification Portal.

See [Send an end customer a link to the Verification Portal](https://platform.claude.com/docs/en/manage-claude/user-profiles-verification-portal?sdk=http) for when to create the link and what the end customer sees.

### Path parameters

- `user_profile_id: string`

  The ID of the user profile the action is for (`uprof_...`).

### Headers

- `"anthropic-version": optional string`

  The version of the Claude API you want to use.

  Read more about versioning and our version history [here](https://platform.claude.com/docs/en/api/versioning?sdk=http).

- `"anthropic-workspace-id": optional string`

  Optional header to select the Workspace for this request. The value is a Workspace ID (for example, `wrkspc_011CZkZaBF1tNoB5wlCeusgy`).

  Only needed for credentials that can act on more than one Workspace. A credential that belongs to a specific Workspace may omit it; if sent, it must match that Workspace.

### Body parameters

- `action: UserProfileAction`

  The action that the person who opens the URL takes.

  - `UserProfileEnrollEndUserAction object`

    The end-user that the profile represents enrolls in a program.

    - `type: "enroll_end_user"`

### Returns

- `UserProfileActionURL object`

  A URL to give to the person who takes the requested action.

  - `type: "user_profile_action_url"`

    Object type. Always `user_profile_action_url`.

  - `expires_at: string`

    When the URL stops working, in RFC 3339 format.

    format: date-time

  - `url: string`

    The URL to give to the person who takes the action. Anyone who holds it can open it until `expires_at`.

### Example

```bash
curl https://api.anthropic.com/v1/user_profiles/$USER_PROFILE_ID/action_urls \
    -H 'Content-Type: application/json' \
    -H 'anthropic-version: 2026-10-21' \
    -H "Authorization: Bearer $ANTHROPIC_API_KEY" \
    -d '{
          "action": {
            "type": "enroll_end_user"
          }
        }'
```

#### Response (200)

```json
{
  "expires_at": "2026-03-15T10:15:00Z",
  "type": "user_profile_action_url",
  "url": "https://platform.claude.com/user-profiles/enrollment/M3J0bGJxZ2ppMnptbnB1"
}
```

### Example (Google Cloud, Anthropic managed)

```bash
curl https://claude.googleapis.com/v1/projects/$ANTHROPIC_GOOGLE_CLOUD_PROJECT/locations/global/claudeOrganization/invoke/v1/user_profiles/$USER_PROFILE_ID/action_urls \
    -H 'Content-Type: application/json' \
    -H 'anthropic-version: 2026-10-21' \
    -H "Authorization: Bearer $(gcloud auth application-default print-access-token)" \
    -d '{
          "action": {
            "type": "enroll_end_user"
          }
        }'
```

## Domain types

### User Profile Action

- `UserProfileAction = UserProfileEnrollEndUserAction`

  The action that the person who opens the URL takes, discriminated by `type`.

  - `UserProfileEnrollEndUserAction object`

    The end-user that the profile represents enrolls in a program.

    - `type: "enroll_end_user"`

### User Profile Action URL

- `UserProfileActionURL object`

  A URL to give to the person who takes the requested action.

  - `type: "user_profile_action_url"`

    Object type. Always `user_profile_action_url`.

  - `expires_at: string`

    When the URL stops working, in RFC 3339 format.

    format: date-time

  - `url: string`

    The URL to give to the person who takes the action. Anyone who holds it can open it until `expires_at`.

### User Profile Enroll End User Action

- `UserProfileEnrollEndUserAction object`

  The end-user that the profile represents enrolls in a program.

  - `type: "enroll_end_user"`