---
title: Create Action URL
url: https://platform.claude.com/docs/en/api/user_profiles/action_urls/create
---

# Create Action URL

**POST** `/v1/user_profiles/{user_profile_id}/action_urls`

Create a link that sends the profile's end customer to the Verification Portal.

See [Send an end customer a link to the Verification Portal](https://platform.claude.com/docs/en/manage-claude/user-profiles-verification-portal?sdk=http) for when to create the link and what the end customer sees.

## Path parameters

- `user_profile_id: string`

  The ID of the user profile the action is for (`uprof_...`).

## Headers

- `"anthropic-version": optional string`

  The version of the Claude API you want to use.

  Read more about versioning and our version history [here](https://platform.claude.com/docs/en/api/versioning?sdk=http).

- `"anthropic-workspace-id": optional string`

  Optional header to select the Workspace for this request. The value is a Workspace ID (for example, `wrkspc_011CZkZaBF1tNoB5wlCeusgy`).

  Only needed for credentials that can act on more than one Workspace. A credential that belongs to a specific Workspace may omit it; if sent, it must match that Workspace.

## Body parameters

- `action: UserProfileAction`

  The action that the person who opens the URL takes.

  - `UserProfileEnrollEndUserAction object`

    The end-user that the profile represents enrolls in a program.

    - `type: "enroll_end_user"`

## Returns

- `UserProfileActionURL object`

  A URL to give to the person who takes the requested action.

  - `type: "user_profile_action_url"`

    Object type. Always `user_profile_action_url`.

  - `expires_at: string`

    When the URL stops working, in RFC 3339 format.

    format: date-time

  - `url: string`

    The URL to give to the person who takes the action. Anyone who holds it can open it until `expires_at`.

## Example

```bash
curl https://api.anthropic.com/v1/user_profiles/$USER_PROFILE_ID/action_urls \
    -H 'Content-Type: application/json' \
    -H 'anthropic-version: 2026-10-21' \
    -H "Authorization: Bearer $ANTHROPIC_API_KEY" \
    -d '{
          "action": {
            "type": "enroll_end_user"
          }
        }'
```

### Response (200)

```json
{
  "expires_at": "2026-03-15T10:15:00Z",
  "type": "user_profile_action_url",
  "url": "https://platform.claude.com/user-profiles/enrollment/M3J0bGJxZ2ppMnptbnB1"
}
```

## Example (Google Cloud, Anthropic managed)

```bash
curl https://claude.googleapis.com/v1/projects/$ANTHROPIC_GOOGLE_CLOUD_PROJECT/locations/global/claudeOrganization/invoke/v1/user_profiles/$USER_PROFILE_ID/action_urls \
    -H 'Content-Type: application/json' \
    -H 'anthropic-version: 2026-10-21' \
    -H "Authorization: Bearer $(gcloud auth application-default print-access-token)" \
    -d '{
          "action": {
            "type": "enroll_end_user"
          }
        }'
```