---
title: Create User Profile
url: https://platform.claude.com/docs/en/api/user_profiles/create
---

# Create User Profile

**POST** `/v1/user_profiles`

Register one of your end customers and get the ID to send on the requests you make for them.

See the [User profiles guide](https://platform.claude.com/docs/en/manage-claude/user-profiles?sdk=http#create-a-profile-for-each-end-customer) for what to send.

## Headers

- `"anthropic-version": optional string`

  The version of the Claude API you want to use.

  Read more about versioning and our version history [here](https://platform.claude.com/docs/en/api/versioning?sdk=http).

- `"anthropic-workspace-id": optional string`

  Optional header to select the Workspace for this request. The value is a Workspace ID (for example, `wrkspc_011CZkZaBF1tNoB5wlCeusgy`).

  Only needed for credentials that can act on more than one Workspace. A credential that belongs to a specific Workspace may omit it; if sent, it must match that Workspace.

## Body parameters

- `access_type: optional UserProfileAccessType`

  How the platform uses the API for this entity. `application` (default): the profile represents an individual end-user of the platform's product. `passthrough`: the profile identifies a company the platform resells Claude access to.

  - `"application"`

    The user profile represents an individual end-user of a product that the platform builds on the API. New profiles get this value by default.

  - `"passthrough"`

    The user profile represents a company that the platform resells Claude access to.

- `external_user_details: optional UserProfileExternalUserDetailsParams`

  Details about the entity this profile represents, as the platform states them. Every field is optional. Not accepted under the legacy `user-profiles-2026-03-24` and `user-profiles-2026-08-18` beta headers, which take the top-level `external_id` (and, under `user-profiles-2026-08-18`, `external_user_onboarded_at`) instead.

  - `account_status: optional UserProfileExternalUserAccountStatus or null`

    The status of the entity's account on the platform: `active`, `suspended` or `blocked`.

    - `"active"`

      The platform has neither restricted nor barred the account of the entity that the user profile represents.

    - `"suspended"`

      The platform has restricted the account of the entity that the user profile represents and may restore it.

    - `"blocked"`

      The platform has barred the account of the entity that the user profile represents.

  - `country: optional string or null`

    The country of the entity (not of the platform), as the platform determines it: an ISO 3166-1 alpha-2 code in upper case, for example `US`. Only the form, two uppercase ASCII letters, is checked.

    pattern: ^[A-Z]{2}$

  - `email_hash: optional string or null`

    A hash of the entity's email address, computed by the platform. Anthropic treats it as an opaque string and does not prescribe the hash function. 1 to 255 characters.

    minLength: 1, maxLength: 255

  - `entity_type: optional UserProfileExternalUserEntityType or null`

    What kind of entity the profile represents: `individual`, `business`, `non_profit` or `government`.

    - `"individual"`

    - `"business"`

    - `"non_profit"`

    - `"government"`

  - `name_hash: optional string or null`

    A hash of the entity's name, computed by the platform. Anthropic treats it as an opaque string and does not prescribe the hash function. 1 to 255 characters.

    minLength: 1, maxLength: 255

  - `onboarded_at: optional string`

    When the entity opened its account with the platform, in RFC 3339 format: for an `application` profile, when the end-user signed up; for a `passthrough` profile, when the company became the platform's customer. Must be a complete timestamp no more than 1 minute in the future.

    format: date-time

  - `reference_id: optional string or null`

    The platform's own reference for the entity, for example the key of the end-user's row in the platform's database. Not interpreted by Anthropic and not enforced unique. 1 to 255 characters.

    minLength: 1, maxLength: 255

- `metadata: optional map[string]`

  Free-form key-value data to attach to this user profile. Maximum 16 keys, with keys up to 64 characters and values up to 512 characters. Values must be non-empty strings.

- `name: optional string or null`

  Optional for all profiles. Real-world name of the entity this profile represents (company or individual); for a company the platform resells Claude access to (`access_type` `passthrough`), that company's name where known. Maximum 255 characters.

  minLength: 1, maxLength: 255

## Returns

- `UserProfile object`

  A record of an entity that the platform serves through the API, such as an end-user of the platform's product or a company that the platform resells Claude access to.

  A Messages, Message Batches or token counting request can send a profile's `id` in the `anthropic-user-profile-id` header to attribute the request to that entity.

  - `type: "user_profile"`

    Object type. Always `user_profile`.

  - `id: string`

    Unique identifier for this user profile, prefixed `uprof_`.

  - `access_type: UserProfileAccessType`

    How the platform uses the API for this entity: `application` (default) or `passthrough`. Absent under the legacy `user-profiles-2026-03-24` beta header.

    - `"application"`

      The user profile represents an individual end-user of a product that the platform builds on the API. New profiles get this value by default.

    - `"passthrough"`

      The user profile represents a company that the platform resells Claude access to.

  - `created_at: string`

    When this user profile was created, in RFC 3339 format.

    format: date-time

  - `enforcement_actions: array of UserProfileEnforcementAction`

    The enforcement actions open on this profile; empty when none is open. Absent under the `user-profiles-2026-09-04` and earlier beta headers.

    - `UserProfileEnforcementActionRestriction object`

      Anthropic has limited how it serves the end user until the action is resolved. The end user may still be served in part.

      - `type: "restriction"`

      - `id: string`

        The action's ID (`enac_...`), stable while the action is open.

      - `action: UserProfileEnforcementActionNextStep or null`

        The next step on the action: `verify` or `null`. `verify`: the end user can clear it now by passing an identity check. `null`: there is nothing the end user can do now to clear it, including while Anthropic reviews an identity check the end user submitted.

      - `expires_at: string or null`

        When the action ends on its own, in RFC 3339 format; it stops showing once this time has passed. `null` when it has no end date, and always `null` when `reason` is `account_compromise`.

        format: date-time

      - `opened_at: string`

        When Anthropic opened the action, in RFC 3339 format.

        format: date-time

      - `reason: UserProfileEnforcementActionReason`

        Why Anthropic placed the limit: `unsupported_region`, `fraud_or_abuse`, `high_harm`, `usage_policy_violation`, `account_compromise` or `unspecified`.

        - `"unsupported_region"`

        - `"fraud_or_abuse"`

        - `"high_harm"`

        - `"usage_policy_violation"`

        - `"account_compromise"`

        - `"unspecified"`

    - `UserProfileEnforcementActionBan object`

      Anthropic has stopped serving the end user where the ban applies and does not plan to serve them there again.

      - `type: "ban"`

      - `id: string`

        The action's ID (`enac_...`), stable while the action is open.

      - `action: UserProfileEnforcementActionNextStep or null`

        Always `null`: the end user cannot clear a ban.

      - `expires_at: string or null`

        Always `null`: a ban has no end date.

        format: date-time

      - `opened_at: string`

        When Anthropic opened the action, in RFC 3339 format.

        format: date-time

      - `reason: UserProfileEnforcementActionReason`

        Why Anthropic placed the limit: `unsupported_region`, `fraud_or_abuse`, `high_harm`, `usage_policy_violation`, `account_compromise` or `unspecified`.

  - `enforcement_status: UserProfileEnforcementStatus`

    Anthropic's enforcement status of this profile, from its open enforcement actions and any identity check under review, by the first rule that applies: `banned` while any open action is a `ban`; `pending` while a restriction that an identity check can clear is open, the end user has submitted that check, Anthropic's review of it has not ended, and no open action's `reason` is `account_compromise`; `restricted` while any action is open; `unrestricted` while none is. Absent under the `user-profiles-2026-09-04` and earlier beta headers.

    - `"unrestricted"`

    - `"pending"`

    - `"restricted"`

    - `"banned"`

  - `external_user_details: UserProfileExternalUserDetails`

    Details about the entity this profile represents, as the platform states them; not verified by Anthropic. Every field is present, `null` until the platform supplies a value. Absent under the legacy `user-profiles-2026-03-24` and `user-profiles-2026-08-18` beta headers, which serve `reference_id` as the top-level `external_id` and, under `user-profiles-2026-08-18`, `onboarded_at` as `external_user_onboarded_at`.

    - `account_status: UserProfileExternalUserAccountStatus or null`

      The status of the entity's account on the platform: `active`, `suspended` or `blocked`. `null` until the platform supplies one.

      - `"active"`

        The platform has neither restricted nor barred the account of the entity that the user profile represents.

      - `"suspended"`

        The platform has restricted the account of the entity that the user profile represents and may restore it.

      - `"blocked"`

        The platform has barred the account of the entity that the user profile represents.

    - `country: string or null`

      The country the platform associates with the entity, as an ISO 3166-1 alpha-2 code. `null` until the platform supplies one.

    - `email_hash: string or null`

      The platform-computed hash of the entity's email address. `null` until the platform supplies one.

    - `entity_type: UserProfileExternalUserEntityType or null`

      What kind of entity the profile represents: `individual`, `business`, `non_profit` or `government`. `null` until the platform supplies one.

      - `"individual"`

      - `"business"`

      - `"non_profit"`

      - `"government"`

    - `name_hash: string or null`

      The platform-computed hash of the entity's name. `null` until the platform supplies one.

    - `onboarded_at: string or null`

      When the entity opened its account with the platform, as stated by the platform, in RFC 3339 format (UTC). `null` until the platform supplies one.

      format: date-time

    - `reference_id: string or null`

      The platform's own reference for the entity. `null` until the platform supplies one.

  - `metadata: map[string]`

    Arbitrary key-value metadata. Maximum 16 pairs, keys up to 64 chars, values up to 512 chars.

  - `name: string or null`

    Real-world name of the entity this profile represents (company or individual). For a company the platform resells Claude access to (`access_type` `passthrough`) this is that company's name. `null` until the platform supplies one.

  - `programs: UserProfilePrograms`

    The profile's standing in each Anthropic program, such as the Cyber Verification Program. Present when the request sends no user-profiles beta header; absent under the `user-profiles-2026-09-04` and earlier beta headers, which serve `trust_grants` instead.

    - `cyber: UserProfileCyberProgram or null`

      The profile's standing in the Cyber Verification Program. `null` when the profile has no status in it. Only retrieving the profile gives the full answer: a list or update response can show `null`, or a status other than `active`, for a profile that reads `active` when retrieved.

      - `requirements: UserProfileCyberRequirements or null`

        What a request that names the profile must allow to get the relaxed safeguards of every `active` tier. `null` when no tier is `active`, and wherever `tiers` is `{}`.

        - `data_retention: boolean`

          Whether Anthropic must be able to retain the request's inference data.

        - `human_review: boolean`

          Whether Anthropic personnel must be allowed to review the data retained from the request.

      - `status: UserProfileProgramStatus`

        `active` when at least one tier is `active`, or when the profile has the program's access to earlier models. That access is not a tier: a profile that has it alone reads `active` with every tier `inactive`, or with `tiers` `{}` on a response that does not report tiers. When nothing is `active`, `pending` means that an application or enrollment is under review, or that what Anthropic approved does not yet apply to this profile, and `rejected` means that the application or enrollment was declined.

        - `"active"`

          The profile is in the program.

        - `"pending"`

          The profile is not in the program yet, and something is still awaited.

        - `"rejected"`

          The profile is not in the program and nothing is awaited: Anthropic has declined, or has withdrawn an earlier approval.

      - `tiers: map[UserProfileCyberTier]`

        The program's tiers, keyed by tier: `a` (Specialized Access), `b` (Red Team Access) and `c` (Defense Access). A response reports either every tier or none. When it reports them, as retrieving the profile normally does, every tier has a key, whether or not it applies to the profile. When it does not, as in the list of user profiles, `tiers` is `{}`, which does not mean that the tiers are inactive. No tier implies another, so read the tier you need. Anthropic may add tiers; ignore a key you do not recognize.

        - `status: "active" or "inactive"`

          `active` when the tier applies to the profile, otherwise `inactive`. The response does not say why a tier is `inactive`: it can be in review, declined, withdrawn, never applied for, or approved but not applied to this profile.

          - `"active"`

          - `"inactive"`

    - `efs: UserProfileEfsProgram or null`

      The profile's standing in Enterprise Frontier Safeguards. `null` unless the platform's attestation for the program is in place on this profile, or the entity it represents has applied to the program. A list of user profiles does not report this program: there it reads `null` for every profile, so retrieve the profile to read it.

      - `features: map[UserProfileEfsFeature]`

        The program's features, keyed by feature: `data_retention_exemption` (use of models that normally require data retention, without the data being retained), `cmek` (customer-managed encryption keys) and `storage` (customer-owned storage). Every feature that the caller's organization may read has a key, whether or not it is approved; a missing key does not mean that the feature is inactive. Anthropic may add features; ignore a key you do not recognize.

        - `status: "active" or "inactive"`

          `active` when Anthropic has approved the entity the profile represents to use the feature, otherwise `inactive`. `active` does not mean that the feature is set up or switched on, which is a separate step.

          - `"active"`

          - `"inactive"`

      - `status: UserProfileProgramStatus`

        Anthropic's decision on the entity the profile represents: `pending` while it is awaited, `active` once Anthropic has approved the entity for the program, or `rejected` once Anthropic has declined or has removed the entity from the program. `active` does not mean that any one feature is approved: read the feature you need in `features`.

  - `updated_at: string`

    When this user profile was last modified, in RFC 3339 format. It normally also updates shortly after Anthropic gives the profile an approval or withdraws one. Other changes to the statuses that Anthropic reports do not always update it, so read the status itself rather than watching this timestamp.

    format: date-time

## Example

```bash
curl https://api.anthropic.com/v1/user_profiles \
    -H 'Content-Type: application/json' \
    -H 'anthropic-version: 2026-10-21' \
    -H "Authorization: Bearer $ANTHROPIC_API_KEY" \
    -d '{
          "external_user_details": {
            "account_status": "active",
            "country": "US",
            "entity_type": "business",
            "onboarded_at": "2024-11-02T08:15:00Z",
            "reference_id": "user_12345"
          },
          "metadata": {},
          "name": "Example User"
        }'
```

### Response (200)

```json
{
  "id": "uprof_011CZkZCu8hGbp5mYRQgUmz9",
  "access_type": "application",
  "created_at": "2026-03-15T10:00:00Z",
  "enforcement_actions": [],
  "enforcement_status": "unrestricted",
  "external_user_details": {
    "account_status": "active",
    "country": "US",
    "email_hash": null,
    "entity_type": "business",
    "name_hash": null,
    "onboarded_at": "2024-11-02T08:15:00Z",
    "reference_id": "user_12345"
  },
  "metadata": {},
  "name": "Example User",
  "programs": {
    "cyber": {
      "requirements": null,
      "status": "active",
      "tiers": {
        "a": {
          "status": "inactive"
        },
        "b": {
          "status": "inactive"
        },
        "c": {
          "status": "inactive"
        }
      }
    },
    "efs": null
  },
  "type": "user_profile",
  "updated_at": "2026-03-15T10:00:00Z"
}
```

## Example (Claude Platform on AWS)

```bash
curl https://aws-external-anthropic.$AWS_REGION.api.aws/v1/user_profiles \
    -H 'Content-Type: application/json' \
    -H 'anthropic-version: 2026-10-21' \
    --aws-sigv4 "aws:amz:$AWS_REGION:aws-external-anthropic" \
    --user "$AWS_ACCESS_KEY_ID:$AWS_SECRET_ACCESS_KEY" \
    -H "x-amz-security-token: $AWS_SESSION_TOKEN" \
    -H "anthropic-workspace-id: $ANTHROPIC_AWS_WORKSPACE_ID" \
    -d '{
          "external_user_details": {
            "account_status": "active",
            "country": "US",
            "entity_type": "business",
            "onboarded_at": "2024-11-02T08:15:00Z",
            "reference_id": "user_12345"
          },
          "metadata": {},
          "name": "Example User"
        }'
```

## Example (Google Cloud, Anthropic managed)

```bash
curl https://claude.googleapis.com/v1/projects/$ANTHROPIC_GOOGLE_CLOUD_PROJECT/locations/global/claudeOrganization/invoke/v1/user_profiles \
    -H 'Content-Type: application/json' \
    -H 'anthropic-version: 2026-10-21' \
    -H "Authorization: Bearer $(gcloud auth application-default print-access-token)" \
    -d '{
          "external_user_details": {
            "account_status": "active",
            "country": "US",
            "entity_type": "business",
            "onboarded_at": "2024-11-02T08:15:00Z",
            "reference_id": "user_12345"
          },
          "metadata": {},
          "name": "Example User"
        }'
```