---
title: Delete User Profile
url: https://platform.claude.com/docs/en/api/user_profiles/delete
---

# Delete User Profile

**DELETE** `/v1/user_profiles/{user_profile_id}`

Delete a user profile, for example when the end customer closes their account.

Stop sending the profile's ID first. See the [User profiles guide](https://platform.claude.com/docs/en/manage-claude/user-profiles?sdk=http#delete-a-profile) for what happens after a delete.

## Path parameters

- `user_profile_id: string`

  The ID of the user profile to delete (`uprof_...`).

## Headers

- `"anthropic-version": optional string`

  The version of the Claude API you want to use.

  Read more about versioning and our version history [here](https://platform.claude.com/docs/en/api/versioning?sdk=http).

- `"anthropic-workspace-id": optional string`

  Optional header to select the Workspace for this request. The value is a Workspace ID (for example, `wrkspc_011CZkZaBF1tNoB5wlCeusgy`).

  Only needed for credentials that can act on more than one Workspace. A credential that belongs to a specific Workspace may omit it; if sent, it must match that Workspace.

## Returns

- `DeletedUserProfile object`

  - `type: "user_profile_deleted"`

    Object type. Always `user_profile_deleted`.

  - `user_profile_id: string`

    Identifier of the deleted user profile, prefixed `uprof_`.

  - `id: string`

    **Deprecated**: Use `user_profile_id` instead; `id` always has the same value.

    Identifier of the deleted user profile, prefixed `uprof_`.

## Example

```bash
curl https://api.anthropic.com/v1/user_profiles/$USER_PROFILE_ID \
    -X DELETE \
    -H 'anthropic-version: 2026-10-21' \
    -H "Authorization: Bearer $ANTHROPIC_API_KEY"
```

### Response (200)

```json
{
  "id": "uprof_011CZkZCu8hGbp5mYRQgUmz9",
  "type": "user_profile_deleted",
  "user_profile_id": "uprof_011CZkZCu8hGbp5mYRQgUmz9"
}
```

## Example (Claude Platform on AWS)

```bash
curl https://aws-external-anthropic.$AWS_REGION.api.aws/v1/user_profiles/$USER_PROFILE_ID \
    -X DELETE \
    -H 'anthropic-version: 2026-10-21' \
    --aws-sigv4 "aws:amz:$AWS_REGION:aws-external-anthropic" \
    --user "$AWS_ACCESS_KEY_ID:$AWS_SECRET_ACCESS_KEY" \
    -H "x-amz-security-token: $AWS_SESSION_TOKEN" \
    -H "anthropic-workspace-id: $ANTHROPIC_AWS_WORKSPACE_ID"
```

## Example (Google Cloud, Anthropic managed)

```bash
curl https://claude.googleapis.com/v1/projects/$ANTHROPIC_GOOGLE_CLOUD_PROJECT/locations/global/claudeOrganization/invoke/v1/user_profiles/$USER_PROFILE_ID \
    -X DELETE \
    -H 'anthropic-version: 2026-10-21' \
    -H "Authorization: Bearer $(gcloud auth application-default print-access-token)"
```