---
title: Get User Profile
url: https://platform.claude.com/docs/en/api/user_profiles/retrieve
---

# Get User Profile

**GET** `/v1/user_profiles/{user_profile_id}`

Get a user profile by ID to check the details stored for it.

See the [User profiles guide](https://platform.claude.com/docs/en/manage-claude/user-profiles?sdk=http) for how to set up and manage profiles.

## Path parameters

- `user_profile_id: string`

  The ID of the user profile to get (`uprof_...`).

## Headers

- `"anthropic-version": optional string`

  The version of the Claude API you want to use.

  Read more about versioning and our version history [here](https://platform.claude.com/docs/en/api/versioning?sdk=http).

- `"anthropic-workspace-id": optional string`

  Optional header to select the Workspace for this request. The value is a Workspace ID (for example, `wrkspc_011CZkZaBF1tNoB5wlCeusgy`).

  Only needed for credentials that can act on more than one Workspace. A credential that belongs to a specific Workspace may omit it; if sent, it must match that Workspace.

## Returns

- `UserProfile object`

  A record of an entity that the platform serves through the API, such as an end-user of the platform's product or a company that the platform resells Claude access to.

  A Messages, Message Batches or token counting request can send a profile's `id` in the `anthropic-user-profile-id` header to attribute the request to that entity.

  - `type: "user_profile"`

    Object type. Always `user_profile`.

  - `id: string`

    Unique identifier for this user profile, prefixed `uprof_`.

  - `access_type: UserProfileAccessType`

    How the platform uses the API for this entity: `application` (default) or `passthrough`. Absent under the legacy `user-profiles-2026-03-24` beta header.

    - `"application"`

      The user profile represents an individual end-user of a product that the platform builds on the API. New profiles get this value by default.

    - `"passthrough"`

      The user profile represents a company that the platform resells Claude access to.

  - `created_at: string`

    When this user profile was created, in RFC 3339 format.

    format: date-time

  - `enforcement_actions: array of UserProfileEnforcementAction`

    The enforcement actions open on this profile; empty when none is open. Absent under the `user-profiles-2026-09-04` and earlier beta headers.

    - `UserProfileEnforcementActionRestriction object`

      Anthropic has limited how it serves the end user until the action is resolved. The end user may still be served in part.

      - `type: "restriction"`

      - `id: string`

        The action's ID (`enac_...`), stable while the action is open.

      - `action: UserProfileEnforcementActionNextStep or null`

        The next step on the action: `verify` or `null`. `verify`: the end user can clear it now by passing an identity check. `null`: there is nothing the end user can do now to clear it, including while Anthropic reviews an identity check the end user submitted.

      - `expires_at: string or null`

        When the action ends on its own, in RFC 3339 format; it stops showing once this time has passed. `null` when it has no end date, and always `null` when `reason` is `account_compromise`.

        format: date-time

      - `opened_at: string`

        When Anthropic opened the action, in RFC 3339 format.

        format: date-time

      - `reason: UserProfileEnforcementActionReason`

        Why Anthropic placed the limit: `unsupported_region`, `fraud_or_abuse`, `high_harm`, `usage_policy_violation`, `account_compromise` or `unspecified`.

        - `"unsupported_region"`

        - `"fraud_or_abuse"`

        - `"high_harm"`

        - `"usage_policy_violation"`

        - `"account_compromise"`

        - `"unspecified"`

    - `UserProfileEnforcementActionBan object`

      Anthropic has stopped serving the end user where the ban applies and does not plan to serve them there again.

      - `type: "ban"`

      - `id: string`

        The action's ID (`enac_...`), stable while the action is open.

      - `action: UserProfileEnforcementActionNextStep or null`

        Always `null`: the end user cannot clear a ban.

      - `expires_at: string or null`

        Always `null`: a ban has no end date.

        format: date-time

      - `opened_at: string`

        When Anthropic opened the action, in RFC 3339 format.

        format: date-time

      - `reason: UserProfileEnforcementActionReason`

        Why Anthropic placed the limit: `unsupported_region`, `fraud_or_abuse`, `high_harm`, `usage_policy_violation`, `account_compromise` or `unspecified`.

  - `enforcement_status: UserProfileEnforcementStatus`

    Anthropic's enforcement status of this profile, from its open enforcement actions and any identity check under review, by the first rule that applies: `banned` while any open action is a `ban`; `pending` while a restriction that an identity check can clear is open, the end user has submitted that check, Anthropic's review of it has not ended, and no open action's `reason` is `account_compromise`; `restricted` while any action is open; `unrestricted` while none is. Absent under the `user-profiles-2026-09-04` and earlier beta headers.

    - `"unrestricted"`

    - `"pending"`

    - `"restricted"`

    - `"banned"`

  - `external_user_details: UserProfileExternalUserDetails`

    Details about the entity this profile represents, as the platform states them; not verified by Anthropic. Every field is present, `null` until the platform supplies a value. Absent under the legacy `user-profiles-2026-03-24` and `user-profiles-2026-08-18` beta headers, which serve `reference_id` as the top-level `external_id` and, under `user-profiles-2026-08-18`, `onboarded_at` as `external_user_onboarded_at`.

    - `account_status: UserProfileExternalUserAccountStatus or null`

      The status of the entity's account on the platform: `active`, `suspended` or `blocked`. `null` until the platform supplies one.

      - `"active"`

        The platform has neither restricted nor barred the account of the entity that the user profile represents.

      - `"suspended"`

        The platform has restricted the account of the entity that the user profile represents and may restore it.

      - `"blocked"`

        The platform has barred the account of the entity that the user profile represents.

    - `country: string or null`

      The country the platform associates with the entity, as an ISO 3166-1 alpha-2 code. `null` until the platform supplies one.

    - `email_hash: string or null`

      The platform-computed hash of the entity's email address. `null` until the platform supplies one.

    - `entity_type: UserProfileExternalUserEntityType or null`

      What kind of entity the profile represents: `individual`, `business`, `non_profit` or `government`. `null` until the platform supplies one.

      - `"individual"`

      - `"business"`

      - `"non_profit"`

      - `"government"`

    - `name_hash: string or null`

      The platform-computed hash of the entity's name. `null` until the platform supplies one.

    - `onboarded_at: string or null`

      When the entity opened its account with the platform, as stated by the platform, in RFC 3339 format (UTC). `null` until the platform supplies one.

      format: date-time

    - `reference_id: string or null`

      The platform's own reference for the entity. `null` until the platform supplies one.

  - `metadata: map[string]`

    Arbitrary key-value metadata. Maximum 16 pairs, keys up to 64 chars, values up to 512 chars.

  - `name: string or null`

    Real-world name of the entity this profile represents (company or individual). For a company the platform resells Claude access to (`access_type` `passthrough`) this is that company's name. `null` until the platform supplies one.

  - `programs: UserProfilePrograms`

    The profile's standing in each Anthropic program, such as the Cyber Verification Program. Present when the request sends no user-profiles beta header; absent under the `user-profiles-2026-09-04` and earlier beta headers, which serve `trust_grants` instead.

    - `cyber: UserProfileCyberProgram or null`

      The profile's standing in the Cyber Verification Program. `null` when the profile has no status in it. Only retrieving the profile gives the full answer: a list or update response can show `null`, or a status other than `active`, for a profile that reads `active` when retrieved.

      - `requirements: UserProfileCyberRequirements or null`

        What a request that names the profile must allow to get the relaxed safeguards of every `active` tier. `null` when no tier is `active`, and wherever `tiers` is `{}`.

        - `data_retention: boolean`

          Whether Anthropic must be able to retain the request's inference data.

        - `human_review: boolean`

          Whether Anthropic personnel must be allowed to review the data retained from the request.

      - `status: UserProfileProgramStatus`

        `active` when at least one tier is `active`, or when the profile has the program's access to earlier models. That access is not a tier: a profile that has it alone reads `active` with every tier `inactive`, or with `tiers` `{}` on a response that does not report tiers. When nothing is `active`, `pending` means that an application or enrollment is under review, or that what Anthropic approved does not yet apply to this profile, and `rejected` means that the application or enrollment was declined.

        - `"active"`

          The profile is in the program.

        - `"pending"`

          The profile is not in the program yet, and something is still awaited.

        - `"rejected"`

          The profile is not in the program and nothing is awaited: Anthropic has declined, or has withdrawn an earlier approval.

      - `tiers: map[UserProfileCyberTier]`

        The program's tiers, keyed by tier: `a` (Specialized Access), `b` (Red Team Access) and `c` (Defense Access). A response reports either every tier or none. When it reports them, as retrieving the profile normally does, every tier has a key, whether or not it applies to the profile. When it does not, as in the list of user profiles, `tiers` is `{}`, which does not mean that the tiers are inactive. No tier implies another, so read the tier you need. Anthropic may add tiers; ignore a key you do not recognize.

        - `status: "active" or "inactive"`

          `active` when the tier applies to the profile, otherwise `inactive`. The response does not say why a tier is `inactive`: it can be in review, declined, withdrawn, never applied for, or approved but not applied to this profile.

          - `"active"`

          - `"inactive"`

    - `efs: UserProfileEfsProgram or null`

      The profile's standing in Enterprise Frontier Safeguards. `null` unless the platform's attestation for the program is in place on this profile, or the entity it represents has applied to the program. A list of user profiles does not report this program: there it reads `null` for every profile, so retrieve the profile to read it.

      - `features: map[UserProfileEfsFeature]`

        The program's features, keyed by feature: `data_retention_exemption` (use of models that normally require data retention, without the data being retained), `cmek` (customer-managed encryption keys) and `storage` (customer-owned storage). Every feature that the caller's organization may read has a key, whether or not it is approved; a missing key does not mean that the feature is inactive. Anthropic may add features; ignore a key you do not recognize.

        - `status: "active" or "inactive"`

          `active` when Anthropic has approved the entity the profile represents to use the feature, otherwise `inactive`. `active` does not mean that the feature is set up or switched on, which is a separate step.

          - `"active"`

          - `"inactive"`

      - `status: UserProfileProgramStatus`

        Anthropic's decision on the entity the profile represents: `pending` while it is awaited, `active` once Anthropic has approved the entity for the program, or `rejected` once Anthropic has declined or has removed the entity from the program. `active` does not mean that any one feature is approved: read the feature you need in `features`.

  - `updated_at: string`

    When this user profile was last modified, in RFC 3339 format. It normally also updates shortly after Anthropic gives the profile an approval or withdraws one. Other changes to the statuses that Anthropic reports do not always update it, so read the status itself rather than watching this timestamp.

    format: date-time

## Example

```bash
curl https://api.anthropic.com/v1/user_profiles/$USER_PROFILE_ID \
    -H 'anthropic-version: 2026-10-21' \
    -H "Authorization: Bearer $ANTHROPIC_API_KEY"
```

### Response (200)

```json
{
  "id": "uprof_011CZkZCu8hGbp5mYRQgUmz9",
  "access_type": "application",
  "created_at": "2026-03-15T10:00:00Z",
  "enforcement_actions": [],
  "enforcement_status": "unrestricted",
  "external_user_details": {
    "account_status": "active",
    "country": "US",
    "email_hash": null,
    "entity_type": "business",
    "name_hash": null,
    "onboarded_at": "2024-11-02T08:15:00Z",
    "reference_id": "user_12345"
  },
  "metadata": {},
  "name": "Example User",
  "programs": {
    "cyber": {
      "requirements": null,
      "status": "active",
      "tiers": {
        "a": {
          "status": "inactive"
        },
        "b": {
          "status": "inactive"
        },
        "c": {
          "status": "inactive"
        }
      }
    },
    "efs": null
  },
  "type": "user_profile",
  "updated_at": "2026-03-15T10:00:00Z"
}
```

## Example (Claude Platform on AWS)

```bash
curl https://aws-external-anthropic.$AWS_REGION.api.aws/v1/user_profiles/$USER_PROFILE_ID \
    -H 'anthropic-version: 2026-10-21' \
    --aws-sigv4 "aws:amz:$AWS_REGION:aws-external-anthropic" \
    --user "$AWS_ACCESS_KEY_ID:$AWS_SECRET_ACCESS_KEY" \
    -H "x-amz-security-token: $AWS_SESSION_TOKEN" \
    -H "anthropic-workspace-id: $ANTHROPIC_AWS_WORKSPACE_ID"
```

## Example (Google Cloud, Anthropic managed)

```bash
curl https://claude.googleapis.com/v1/projects/$ANTHROPIC_GOOGLE_CLOUD_PROJECT/locations/global/claudeOrganization/invoke/v1/user_profiles/$USER_PROFILE_ID \
    -H 'anthropic-version: 2026-10-21' \
    -H "Authorization: Bearer $(gcloud auth application-default print-access-token)"
```