---
title: List User Profiles
url: https://platform.claude.com/docs/en/api/user_profiles/list
---

# List User Profiles

**GET** `/v1/user_profiles`

List the user profiles in your organization, newest first by default.

See the [User profiles guide](https://platform.claude.com/docs/en/manage-claude/user-profiles?sdk=http) for how to set up and manage profiles.

## Query parameters

- `"enforcement_status[]": optional array of UserProfileEnforcementStatus`

  Return only the user profiles whose `enforcement_status` is one of these values: `unrestricted`, `pending`, `restricted` or `banned`. Repeat the parameter to match any of several. With it set, a page may hold fewer than `limit` profiles, or none, and still carry a `next_page`: the service examines a bounded number of profiles per request, and only a null `next_page` means the listing is complete. Rejected with `invalid_request_error` under the `user-profiles-2026-09-04` and earlier beta headers. Fails with `overloaded_error` when a profile's enforcement actions cannot be read for the moment.

  - `"unrestricted"`

  - `"pending"`

  - `"restricted"`

  - `"banned"`

- `limit: optional number`

  The maximum number of user profiles to return, from 1 to 100. Defaults to 20.

  format: int32, maximum: 100

- `order: optional UserProfileListOrder`

  The sort direction, applied to the field that `order_by` selects. Defaults to `desc`.

  - `"asc"`

    Oldest first when `order_by` is `created_at`, or names in ascending order when `order_by` is `name`.

  - `"desc"`

    Newest first when `order_by` is `created_at`, or names in descending order when `order_by` is `name`. This is the default.

- `order_by: optional UserProfileListOrderBy`

  The field to sort user profiles by, in the direction that `order` sets. Defaults to `created_at`.

  - `"created_at"`

    Sort by when each user profile was created. This is the default.

  - `"name"`

    Sort by `name`, ignoring the case of ASCII letters. Profiles without a name come last in either direction.

- `page: optional string`

  The cursor for the page to return, taken from `next_page` in a previous response.

  Leave it out to get the first page.

## Headers

- `"anthropic-version": optional string`

  The version of the Claude API you want to use.

  Read more about versioning and our version history [here](https://platform.claude.com/docs/en/api/versioning?sdk=http).

- `"anthropic-workspace-id": optional string`

  Optional header to select the Workspace for this request. The value is a Workspace ID (for example, `wrkspc_011CZkZaBF1tNoB5wlCeusgy`).

  Only needed for credentials that can act on more than one Workspace. A credential that belongs to a specific Workspace may omit it; if sent, it must match that Workspace.

## Returns

- `data: array of UserProfile`

  User profiles on this page.

  - `type: "user_profile"`

    Object type. Always `user_profile`.

  - `id: string`

    Unique identifier for this user profile, prefixed `uprof_`.

  - `access_type: UserProfileAccessType`

    How the platform uses the API for this entity: `application` (default) or `passthrough`. Absent under the legacy `user-profiles-2026-03-24` beta header.

    - `"application"`

      The user profile represents an individual end-user of a product that the platform builds on the API. New profiles get this value by default.

    - `"passthrough"`

      The user profile represents a company that the platform resells Claude access to.

  - `created_at: string`

    When this user profile was created, in RFC 3339 format.

    format: date-time

  - `enforcement_actions: array of UserProfileEnforcementAction`

    The enforcement actions open on this profile; empty when none is open. Absent under the `user-profiles-2026-09-04` and earlier beta headers.

    - `UserProfileEnforcementActionRestriction object`

      Anthropic has limited how it serves the end user until the action is resolved. The end user may still be served in part.

      - `type: "restriction"`

      - `id: string`

        The action's ID (`enac_...`), stable while the action is open.

      - `action: UserProfileEnforcementActionNextStep or null`

        The next step on the action: `verify` or `null`. `verify`: the end user can clear it now by passing an identity check. `null`: there is nothing the end user can do now to clear it, including while Anthropic reviews an identity check the end user submitted.

      - `expires_at: string or null`

        When the action ends on its own, in RFC 3339 format; it stops showing once this time has passed. `null` when it has no end date, and always `null` when `reason` is `account_compromise`.

        format: date-time

      - `opened_at: string`

        When Anthropic opened the action, in RFC 3339 format.

        format: date-time

      - `reason: UserProfileEnforcementActionReason`

        Why Anthropic placed the limit: `unsupported_region`, `fraud_or_abuse`, `high_harm`, `usage_policy_violation`, `account_compromise` or `unspecified`.

        - `"unsupported_region"`

        - `"fraud_or_abuse"`

        - `"high_harm"`

        - `"usage_policy_violation"`

        - `"account_compromise"`

        - `"unspecified"`

    - `UserProfileEnforcementActionBan object`

      Anthropic has stopped serving the end user where the ban applies and does not plan to serve them there again.

      - `type: "ban"`

      - `id: string`

        The action's ID (`enac_...`), stable while the action is open.

      - `action: UserProfileEnforcementActionNextStep or null`

        Always `null`: the end user cannot clear a ban.

      - `expires_at: string or null`

        Always `null`: a ban has no end date.

        format: date-time

      - `opened_at: string`

        When Anthropic opened the action, in RFC 3339 format.

        format: date-time

      - `reason: UserProfileEnforcementActionReason`

        Why Anthropic placed the limit: `unsupported_region`, `fraud_or_abuse`, `high_harm`, `usage_policy_violation`, `account_compromise` or `unspecified`.

  - `enforcement_status: UserProfileEnforcementStatus`

    Anthropic's enforcement status of this profile, from its open enforcement actions and any identity check under review, by the first rule that applies: `banned` while any open action is a `ban`; `pending` while a restriction that an identity check can clear is open, the end user has submitted that check, Anthropic's review of it has not ended, and no open action's `reason` is `account_compromise`; `restricted` while any action is open; `unrestricted` while none is. Absent under the `user-profiles-2026-09-04` and earlier beta headers.

    - `"unrestricted"`

    - `"pending"`

    - `"restricted"`

    - `"banned"`

  - `external_user_details: UserProfileExternalUserDetails`

    Details about the entity this profile represents, as the platform states them; not verified by Anthropic. Every field is present, `null` until the platform supplies a value. Absent under the legacy `user-profiles-2026-03-24` and `user-profiles-2026-08-18` beta headers, which serve `reference_id` as the top-level `external_id` and, under `user-profiles-2026-08-18`, `onboarded_at` as `external_user_onboarded_at`.

    - `account_status: UserProfileExternalUserAccountStatus or null`

      The status of the entity's account on the platform: `active`, `suspended` or `blocked`. `null` until the platform supplies one.

      - `"active"`

        The platform has neither restricted nor barred the account of the entity that the user profile represents.

      - `"suspended"`

        The platform has restricted the account of the entity that the user profile represents and may restore it.

      - `"blocked"`

        The platform has barred the account of the entity that the user profile represents.

    - `country: string or null`

      The country the platform associates with the entity, as an ISO 3166-1 alpha-2 code. `null` until the platform supplies one.

    - `email_hash: string or null`

      The platform-computed hash of the entity's email address. `null` until the platform supplies one.

    - `entity_type: UserProfileExternalUserEntityType or null`

      What kind of entity the profile represents: `individual`, `business`, `non_profit` or `government`. `null` until the platform supplies one.

      - `"individual"`

      - `"business"`

      - `"non_profit"`

      - `"government"`

    - `name_hash: string or null`

      The platform-computed hash of the entity's name. `null` until the platform supplies one.

    - `onboarded_at: string or null`

      When the entity opened its account with the platform, as stated by the platform, in RFC 3339 format (UTC). `null` until the platform supplies one.

      format: date-time

    - `reference_id: string or null`

      The platform's own reference for the entity. `null` until the platform supplies one.

  - `metadata: map[string]`

    Arbitrary key-value metadata. Maximum 16 pairs, keys up to 64 chars, values up to 512 chars.

  - `name: string or null`

    Real-world name of the entity this profile represents (company or individual). For a company the platform resells Claude access to (`access_type` `passthrough`) this is that company's name. `null` until the platform supplies one.

  - `programs: UserProfilePrograms`

    The profile's standing in each Anthropic program, such as the Cyber Verification Program. Present when the request sends no user-profiles beta header; absent under the `user-profiles-2026-09-04` and earlier beta headers, which serve `trust_grants` instead.

    - `cyber: UserProfileCyberProgram or null`

      The profile's standing in the Cyber Verification Program. `null` when the profile has no status in it. Only retrieving the profile gives the full answer: a list or update response can show `null`, or a status other than `active`, for a profile that reads `active` when retrieved.

      - `requirements: UserProfileCyberRequirements or null`

        What a request that names the profile must allow to get the relaxed safeguards of every `active` tier. `null` when no tier is `active`, and wherever `tiers` is `{}`.

        - `data_retention: boolean`

          Whether Anthropic must be able to retain the request's inference data.

        - `human_review: boolean`

          Whether Anthropic personnel must be allowed to review the data retained from the request.

      - `status: UserProfileProgramStatus`

        `active` when at least one tier is `active`, or when the profile has the program's access to earlier models. That access is not a tier: a profile that has it alone reads `active` with every tier `inactive`, or with `tiers` `{}` on a response that does not report tiers. When nothing is `active`, `pending` means that an application or enrollment is under review, or that what Anthropic approved does not yet apply to this profile, and `rejected` means that the application or enrollment was declined.

        - `"active"`

          The profile is in the program.

        - `"pending"`

          The profile is not in the program yet, and something is still awaited.

        - `"rejected"`

          The profile is not in the program and nothing is awaited: Anthropic has declined, or has withdrawn an earlier approval.

      - `tiers: map[UserProfileCyberTier]`

        The program's tiers, keyed by tier: `a` (Specialized Access), `b` (Red Team Access) and `c` (Defense Access). A response reports either every tier or none. When it reports them, as retrieving the profile normally does, every tier has a key, whether or not it applies to the profile. When it does not, as in the list of user profiles, `tiers` is `{}`, which does not mean that the tiers are inactive. No tier implies another, so read the tier you need. Anthropic may add tiers; ignore a key you do not recognize.

        - `status: "active" or "inactive"`

          `active` when the tier applies to the profile, otherwise `inactive`. The response does not say why a tier is `inactive`: it can be in review, declined, withdrawn, never applied for, or approved but not applied to this profile.

          - `"active"`

          - `"inactive"`

    - `efs: UserProfileEfsProgram or null`

      The profile's standing in Enterprise Frontier Safeguards. `null` unless the platform's attestation for the program is in place on this profile, or the entity it represents has applied to the program. A list of user profiles does not report this program: there it reads `null` for every profile, so retrieve the profile to read it.

      - `features: map[UserProfileEfsFeature]`

        The program's features, keyed by feature: `data_retention_exemption` (use of models that normally require data retention, without the data being retained), `cmek` (customer-managed encryption keys) and `storage` (customer-owned storage). Every feature that the caller's organization may read has a key, whether or not it is approved; a missing key does not mean that the feature is inactive. Anthropic may add features; ignore a key you do not recognize.

        - `status: "active" or "inactive"`

          `active` when Anthropic has approved the entity the profile represents to use the feature, otherwise `inactive`. `active` does not mean that the feature is set up or switched on, which is a separate step.

          - `"active"`

          - `"inactive"`

      - `status: UserProfileProgramStatus`

        Anthropic's decision on the entity the profile represents: `pending` while it is awaited, `active` once Anthropic has approved the entity for the program, or `rejected` once Anthropic has declined or has removed the entity from the program. `active` does not mean that any one feature is approved: read the feature you need in `features`.

  - `updated_at: string`

    When this user profile was last modified, in RFC 3339 format. It normally also updates shortly after Anthropic gives the profile an approval or withdraws one. Other changes to the statuses that Anthropic reports do not always update it, so read the status itself rather than watching this timestamp.

    format: date-time

- `next_page: string or null`

  Cursor for the next page, or `null` when there are no more results.

## Example

```bash
curl https://api.anthropic.com/v1/user_profiles \
    -H 'anthropic-version: 2026-10-21' \
    -H "Authorization: Bearer $ANTHROPIC_API_KEY"
```

### Response (200)

```json
{
  "data": [
    {
      "id": "uprof_011CZkZCu8hGbp5mYRQgUmz9",
      "access_type": "application",
      "created_at": "2026-03-15T10:00:00Z",
      "enforcement_actions": [],
      "enforcement_status": "unrestricted",
      "external_user_details": {
        "account_status": "active",
        "country": "US",
        "email_hash": null,
        "entity_type": "business",
        "name_hash": null,
        "onboarded_at": "2024-11-02T08:15:00Z",
        "reference_id": "user_12345"
      },
      "metadata": {},
      "name": "Example User",
      "programs": {
        "cyber": {
          "requirements": null,
          "status": "active",
          "tiers": {}
        },
        "efs": null
      },
      "type": "user_profile",
      "updated_at": "2026-03-15T10:00:00Z"
    }
  ],
  "next_page": "page_MjAyNS0wNS0xNFQwMDowMDowMFo="
}
```

## Example (Claude Platform on AWS)

```bash
curl https://aws-external-anthropic.$AWS_REGION.api.aws/v1/user_profiles \
    -H 'anthropic-version: 2026-10-21' \
    --aws-sigv4 "aws:amz:$AWS_REGION:aws-external-anthropic" \
    --user "$AWS_ACCESS_KEY_ID:$AWS_SECRET_ACCESS_KEY" \
    -H "x-amz-security-token: $AWS_SESSION_TOKEN" \
    -H "anthropic-workspace-id: $ANTHROPIC_AWS_WORKSPACE_ID"
```

## Example (Google Cloud, Anthropic managed)

```bash
curl https://claude.googleapis.com/v1/projects/$ANTHROPIC_GOOGLE_CLOUD_PROJECT/locations/global/claudeOrganization/invoke/v1/user_profiles \
    -H 'anthropic-version: 2026-10-21' \
    -H "Authorization: Bearer $(gcloud auth application-default print-access-token)"
```