---
title: Update User Profile
url: https://platform.claude.com/docs/en/api/user_profiles/update
---

# Update User Profile

**POST** `/v1/user_profiles/{user_profile_id}`

Change the details of a user profile, leaving the fields that you don't send as they are.

See the [User profiles guide](https://platform.claude.com/docs/en/manage-claude/user-profiles?sdk=http#update-a-profile) for how each field is updated.

## Path parameters

- `user_profile_id: string`

  The ID of the user profile to update (`uprof_...`).

## Headers

- `"anthropic-version": optional string`

  The version of the Claude API you want to use.

  Read more about versioning and our version history [here](https://platform.claude.com/docs/en/api/versioning?sdk=http).

- `"anthropic-workspace-id": optional string`

  Optional header to select the Workspace for this request. The value is a Workspace ID (for example, `wrkspc_011CZkZaBF1tNoB5wlCeusgy`).

  Only needed for credentials that can act on more than one Workspace. A credential that belongs to a specific Workspace may omit it; if sent, it must match that Workspace.

## Body parameters

- `access_type: optional UserProfileAccessType or null`

  If present, replaces the stored access type. Omit to leave unchanged.

  - `"application"`

    The user profile represents an individual end-user of a product that the platform builds on the API. New profiles get this value by default.

  - `"passthrough"`

    The user profile represents a company that the platform resells Claude access to.

- `external_user_details: optional UserProfileExternalUserDetailsParams`

  Details about the entity this profile represents, as the platform states them. Each field sent replaces the stored value; omit a field to leave it unchanged. Once set, a value cannot be cleared and `null` is rejected. Not accepted under the legacy `user-profiles-2026-03-24` and `user-profiles-2026-08-18` beta headers.

  - `account_status: optional UserProfileExternalUserAccountStatus or null`

    The status of the entity's account on the platform: `active`, `suspended` or `blocked`.

    - `"active"`

      The platform has neither restricted nor barred the account of the entity that the user profile represents.

    - `"suspended"`

      The platform has restricted the account of the entity that the user profile represents and may restore it.

    - `"blocked"`

      The platform has barred the account of the entity that the user profile represents.

  - `country: optional string or null`

    The country of the entity (not of the platform), as the platform determines it: an ISO 3166-1 alpha-2 code in upper case, for example `US`. Only the form, two uppercase ASCII letters, is checked.

    pattern: ^[A-Z]{2}$

  - `email_hash: optional string or null`

    A hash of the entity's email address, computed by the platform. Anthropic treats it as an opaque string and does not prescribe the hash function. 1 to 255 characters.

    minLength: 1, maxLength: 255

  - `entity_type: optional UserProfileExternalUserEntityType or null`

    What kind of entity the profile represents: `individual`, `business`, `non_profit` or `government`.

    - `"individual"`

    - `"business"`

    - `"non_profit"`

    - `"government"`

  - `name_hash: optional string or null`

    A hash of the entity's name, computed by the platform. Anthropic treats it as an opaque string and does not prescribe the hash function. 1 to 255 characters.

    minLength: 1, maxLength: 255

  - `onboarded_at: optional string`

    When the entity opened its account with the platform, in RFC 3339 format: for an `application` profile, when the end-user signed up; for a `passthrough` profile, when the company became the platform's customer. Must be a complete timestamp no more than 1 minute in the future.

    format: date-time

  - `reference_id: optional string or null`

    The platform's own reference for the entity, for example the key of the end-user's row in the platform's database. Not interpreted by Anthropic and not enforced unique. 1 to 255 characters.

    minLength: 1, maxLength: 255

- `metadata: optional map[string]`

  Key-value pairs to merge into the stored metadata. Keys provided overwrite existing values. To remove a key, set its value to an empty string. Keys not provided are left unchanged. Maximum 16 keys, with keys up to 64 characters and values up to 512 characters.

- `name: optional string or null`

  If present, replaces the stored name. Omit to leave unchanged. Maximum 255 characters.

  minLength: 1, maxLength: 255

## Returns

- `UserProfile object`

  A record of an entity that the platform serves through the API, such as an end-user of the platform's product or a company that the platform resells Claude access to.

  A Messages, Message Batches or token counting request can send a profile's `id` in the `anthropic-user-profile-id` header to attribute the request to that entity.

  - `type: "user_profile"`

    Object type. Always `user_profile`.

  - `id: string`

    Unique identifier for this user profile, prefixed `uprof_`.

  - `access_type: UserProfileAccessType`

    How the platform uses the API for this entity: `application` (default) or `passthrough`. Absent under the legacy `user-profiles-2026-03-24` beta header.

    - `"application"`

      The user profile represents an individual end-user of a product that the platform builds on the API. New profiles get this value by default.

    - `"passthrough"`

      The user profile represents a company that the platform resells Claude access to.

  - `created_at: string`

    When this user profile was created, in RFC 3339 format.

    format: date-time

  - `enforcement_actions: array of UserProfileEnforcementAction`

    The enforcement actions open on this profile; empty when none is open. Absent under the `user-profiles-2026-09-04` and earlier beta headers.

    - `UserProfileEnforcementActionRestriction object`

      Anthropic has limited how it serves the end user until the action is resolved. The end user may still be served in part.

      - `type: "restriction"`

      - `id: string`

        The action's ID (`enac_...`), stable while the action is open.

      - `action: UserProfileEnforcementActionNextStep or null`

        The next step on the action: `verify` or `null`. `verify`: the end user can clear it now by passing an identity check. `null`: there is nothing the end user can do now to clear it, including while Anthropic reviews an identity check the end user submitted.

      - `expires_at: string or null`

        When the action ends on its own, in RFC 3339 format; it stops showing once this time has passed. `null` when it has no end date, and always `null` when `reason` is `account_compromise`.

        format: date-time

      - `opened_at: string`

        When Anthropic opened the action, in RFC 3339 format.

        format: date-time

      - `reason: UserProfileEnforcementActionReason`

        Why Anthropic placed the limit: `unsupported_region`, `fraud_or_abuse`, `high_harm`, `usage_policy_violation`, `account_compromise` or `unspecified`.

        - `"unsupported_region"`

        - `"fraud_or_abuse"`

        - `"high_harm"`

        - `"usage_policy_violation"`

        - `"account_compromise"`

        - `"unspecified"`

    - `UserProfileEnforcementActionBan object`

      Anthropic has stopped serving the end user where the ban applies and does not plan to serve them there again.

      - `type: "ban"`

      - `id: string`

        The action's ID (`enac_...`), stable while the action is open.

      - `action: UserProfileEnforcementActionNextStep or null`

        Always `null`: the end user cannot clear a ban.

      - `expires_at: string or null`

        Always `null`: a ban has no end date.

        format: date-time

      - `opened_at: string`

        When Anthropic opened the action, in RFC 3339 format.

        format: date-time

      - `reason: UserProfileEnforcementActionReason`

        Why Anthropic placed the limit: `unsupported_region`, `fraud_or_abuse`, `high_harm`, `usage_policy_violation`, `account_compromise` or `unspecified`.

  - `enforcement_status: UserProfileEnforcementStatus`

    Anthropic's enforcement status of this profile, from its open enforcement actions and any identity check under review, by the first rule that applies: `banned` while any open action is a `ban`; `pending` while a restriction that an identity check can clear is open, the end user has submitted that check, Anthropic's review of it has not ended, and no open action's `reason` is `account_compromise`; `restricted` while any action is open; `unrestricted` while none is. Absent under the `user-profiles-2026-09-04` and earlier beta headers.

    - `"unrestricted"`

    - `"pending"`

    - `"restricted"`

    - `"banned"`

  - `external_user_details: UserProfileExternalUserDetails`

    Details about the entity this profile represents, as the platform states them; not verified by Anthropic. Every field is present, `null` until the platform supplies a value. Absent under the legacy `user-profiles-2026-03-24` and `user-profiles-2026-08-18` beta headers, which serve `reference_id` as the top-level `external_id` and, under `user-profiles-2026-08-18`, `onboarded_at` as `external_user_onboarded_at`.

    - `account_status: UserProfileExternalUserAccountStatus or null`

      The status of the entity's account on the platform: `active`, `suspended` or `blocked`. `null` until the platform supplies one.

      - `"active"`

        The platform has neither restricted nor barred the account of the entity that the user profile represents.

      - `"suspended"`

        The platform has restricted the account of the entity that the user profile represents and may restore it.

      - `"blocked"`

        The platform has barred the account of the entity that the user profile represents.

    - `country: string or null`

      The country the platform associates with the entity, as an ISO 3166-1 alpha-2 code. `null` until the platform supplies one.

    - `email_hash: string or null`

      The platform-computed hash of the entity's email address. `null` until the platform supplies one.

    - `entity_type: UserProfileExternalUserEntityType or null`

      What kind of entity the profile represents: `individual`, `business`, `non_profit` or `government`. `null` until the platform supplies one.

      - `"individual"`

      - `"business"`

      - `"non_profit"`

      - `"government"`

    - `name_hash: string or null`

      The platform-computed hash of the entity's name. `null` until the platform supplies one.

    - `onboarded_at: string or null`

      When the entity opened its account with the platform, as stated by the platform, in RFC 3339 format (UTC). `null` until the platform supplies one.

      format: date-time

    - `reference_id: string or null`

      The platform's own reference for the entity. `null` until the platform supplies one.

  - `metadata: map[string]`

    Arbitrary key-value metadata. Maximum 16 pairs, keys up to 64 chars, values up to 512 chars.

  - `name: string or null`

    Real-world name of the entity this profile represents (company or individual). For a company the platform resells Claude access to (`access_type` `passthrough`) this is that company's name. `null` until the platform supplies one.

  - `programs: UserProfilePrograms`

    The profile's standing in each Anthropic program, such as the Cyber Verification Program. Present when the request sends no user-profiles beta header; absent under the `user-profiles-2026-09-04` and earlier beta headers, which serve `trust_grants` instead.

    - `cyber: UserProfileCyberProgram or null`

      The profile's standing in the Cyber Verification Program. `null` when the profile has no status in it. Only retrieving the profile gives the full answer: a list or update response can show `null`, or a status other than `active`, for a profile that reads `active` when retrieved.

      - `requirements: UserProfileCyberRequirements or null`

        What a request that names the profile must allow to get the relaxed safeguards of every `active` tier. `null` when no tier is `active`, and wherever `tiers` is `{}`.

        - `data_retention: boolean`

          Whether Anthropic must be able to retain the request's inference data.

        - `human_review: boolean`

          Whether Anthropic personnel must be allowed to review the data retained from the request.

      - `status: UserProfileProgramStatus`

        `active` when at least one tier is `active`, or when the profile has the program's access to earlier models. That access is not a tier: a profile that has it alone reads `active` with every tier `inactive`, or with `tiers` `{}` on a response that does not report tiers. When nothing is `active`, `pending` means that an application or enrollment is under review, or that what Anthropic approved does not yet apply to this profile, and `rejected` means that the application or enrollment was declined.

        - `"active"`

          The profile is in the program.

        - `"pending"`

          The profile is not in the program yet, and something is still awaited.

        - `"rejected"`

          The profile is not in the program and nothing is awaited: Anthropic has declined, or has withdrawn an earlier approval.

      - `tiers: map[UserProfileCyberTier]`

        The program's tiers, keyed by tier: `a` (Specialized Access), `b` (Red Team Access) and `c` (Defense Access). A response reports either every tier or none. When it reports them, as retrieving the profile normally does, every tier has a key, whether or not it applies to the profile. When it does not, as in the list of user profiles, `tiers` is `{}`, which does not mean that the tiers are inactive. No tier implies another, so read the tier you need. Anthropic may add tiers; ignore a key you do not recognize.

        - `status: "active" or "inactive"`

          `active` when the tier applies to the profile, otherwise `inactive`. The response does not say why a tier is `inactive`: it can be in review, declined, withdrawn, never applied for, or approved but not applied to this profile.

          - `"active"`

          - `"inactive"`

    - `efs: UserProfileEfsProgram or null`

      The profile's standing in Enterprise Frontier Safeguards. `null` unless the platform's attestation for the program is in place on this profile, or the entity it represents has applied to the program. A list of user profiles does not report this program: there it reads `null` for every profile, so retrieve the profile to read it.

      - `features: map[UserProfileEfsFeature]`

        The program's features, keyed by feature: `data_retention_exemption` (use of models that normally require data retention, without the data being retained), `cmek` (customer-managed encryption keys) and `storage` (customer-owned storage). Every feature that the caller's organization may read has a key, whether or not it is approved; a missing key does not mean that the feature is inactive. Anthropic may add features; ignore a key you do not recognize.

        - `status: "active" or "inactive"`

          `active` when Anthropic has approved the entity the profile represents to use the feature, otherwise `inactive`. `active` does not mean that the feature is set up or switched on, which is a separate step.

          - `"active"`

          - `"inactive"`

      - `status: UserProfileProgramStatus`

        Anthropic's decision on the entity the profile represents: `pending` while it is awaited, `active` once Anthropic has approved the entity for the program, or `rejected` once Anthropic has declined or has removed the entity from the program. `active` does not mean that any one feature is approved: read the feature you need in `features`.

  - `updated_at: string`

    When this user profile was last modified, in RFC 3339 format. It normally also updates shortly after Anthropic gives the profile an approval or withdraws one. Other changes to the statuses that Anthropic reports do not always update it, so read the status itself rather than watching this timestamp.

    format: date-time

## Example

```bash
curl https://api.anthropic.com/v1/user_profiles/$USER_PROFILE_ID \
    -H 'Content-Type: application/json' \
    -H 'anthropic-version: 2026-10-21' \
    -H "Authorization: Bearer $ANTHROPIC_API_KEY" \
    -d '{
          "external_user_details": {
            "account_status": "suspended"
          }
        }'
```

### Response (200)

```json
{
  "id": "uprof_011CZkZCu8hGbp5mYRQgUmz9",
  "access_type": "application",
  "created_at": "2026-03-15T10:00:00Z",
  "enforcement_actions": [],
  "enforcement_status": "unrestricted",
  "external_user_details": {
    "account_status": "active",
    "country": "US",
    "email_hash": null,
    "entity_type": "business",
    "name_hash": null,
    "onboarded_at": "2024-11-02T08:15:00Z",
    "reference_id": "user_12345"
  },
  "metadata": {},
  "name": "Example User",
  "programs": {
    "cyber": {
      "requirements": null,
      "status": "active",
      "tiers": {
        "a": {
          "status": "inactive"
        },
        "b": {
          "status": "inactive"
        },
        "c": {
          "status": "inactive"
        }
      }
    },
    "efs": null
  },
  "type": "user_profile",
  "updated_at": "2026-03-15T10:00:00Z"
}
```

## Example (Claude Platform on AWS)

```bash
curl https://aws-external-anthropic.$AWS_REGION.api.aws/v1/user_profiles/$USER_PROFILE_ID \
    -H 'Content-Type: application/json' \
    -H 'anthropic-version: 2026-10-21' \
    --aws-sigv4 "aws:amz:$AWS_REGION:aws-external-anthropic" \
    --user "$AWS_ACCESS_KEY_ID:$AWS_SECRET_ACCESS_KEY" \
    -H "x-amz-security-token: $AWS_SESSION_TOKEN" \
    -H "anthropic-workspace-id: $ANTHROPIC_AWS_WORKSPACE_ID" \
    -d '{
          "external_user_details": {
            "account_status": "suspended"
          }
        }'
```

## Example (Google Cloud, Anthropic managed)

```bash
curl https://claude.googleapis.com/v1/projects/$ANTHROPIC_GOOGLE_CLOUD_PROJECT/locations/global/claudeOrganization/invoke/v1/user_profiles/$USER_PROFILE_ID \
    -H 'Content-Type: application/json' \
    -H 'anthropic-version: 2026-10-21' \
    -H "Authorization: Bearer $(gcloud auth application-default print-access-token)" \
    -d '{
          "external_user_details": {
            "account_status": "suspended"
          }
        }'
```